# Slack integration
Source: https://claude.com/docs/connectors/slack/index

Install the Claude app in your Slack workspace, and let Claude search Slack with the Slack connector

You can use Claude with Slack in two ways. [Claude Tag](/docs/claude-tag/overview), which an admin sets up once for your whole team, puts Claude inside your Slack workspace, and the Slack connector lets Claude in claude.ai search your workspace's channels, direct messages, and files for context. The connector is available on Team and Enterprise plans and requires the [Claude app in Slack](#install-the-claude-app-in-slack) to be installed first.

By the end of this page you have installed the app and, if your plan includes it, turned on the connector and asked Claude a question that draws on Slack.

The earlier per-user Claude in Slack app, where each person connected their own Claude account to chat with @Claude, is retired. In a workspace that no organization has connected to Claude Tag, people who mention or message @Claude get a reply that the workspace isn't set up for Claude Tag.

> [!NOTE]
>
> These cases are covered on other pages:
>
> * **Setting up Claude for your team in Slack**: see [Set up Claude Tag](/docs/claude-tag/admins/setup-overview). Claude Tag is available on [Team and Enterprise plans](/docs/claude-tag/overview#plans-that-include-claude-tag).
> * **Moving from the earlier per-user Claude in Slack app**: see [Migrate from the earlier Claude in Slack](/docs/claude-tag/admins/migrate-from-earlier).
> * **Using Claude on your own on a Pro, Max, or Ultra plan**: see [Projects in Claude Code](https://code.claude.com/docs/en/claude-projects).

## Install the Claude app in Slack

A Slack admin adds the app to the workspace.

**1. Find the app**

Open the Claude app's listing in the Slack App Marketplace.

**2. Add the app to Slack**

Select **Add to Slack**, then review and approve the app for your organization.

**3. Choose where to deploy**

Deploy the app org-wide or to specific workspaces.

To add the app to more workspaces later, open your Slack management workspace, go to **Integrations > Installed apps > Add to more workspaces**, and turn on each workspace that should have it.

To set up Claude to answer in the workspace, see [Set up Claude Tag](/docs/claude-tag/admins/setup-overview).

## Search Slack with the connector

The Slack connector is available on Team and Enterprise plans. With it turned on, Claude in claude.ai can search your workspace's channels, direct messages, and files to answer your questions. Install the [Claude app in Slack](#install-the-claude-app-in-slack) before you enable the connector.

### Enable the connector

An Owner enables the connector for the organization once, and then each member connects their own account.

**1. Enable the connector for your organization**

An Owner goes to [**Organization settings > Connectors**](https://claude.ai/admin-settings/connectors) in claude.ai and enables the Slack connector.

**2. Open your connectors**

Go to [**Customize > Connectors**](https://claude.ai/customize/connectors) in claude.ai. **Customize** is the page that holds your connectors, skills, and plugins.

**3. Connect Slack**

Find **Slack** and select **Connect**.

When the connection succeeds, the **Connect** button on the Slack connector changes to **Disconnect**.

### Try the connector

In a conversation, select **+** at the lower left of the message box, select **Connectors**, and turn on **Slack**. Then ask a question about something discussed in your workspace. For example, ask Claude:

* What did the team decide about the launch date in #product-planning last week?
* Find the thread about the vendor contract renewal and summarize it

Claude searches your workspace's channels, direct messages, and files and answers from what it finds.

## Manage your connections

You can check the app's connection from inside Slack, and disconnect either the app or the connector separately.

To view your connection status, select **Claude** in your Slack sidebar and open the **Home** tab, which shows your connection details.

To disconnect, use the surface that matches what you want to remove:

* **Claude app in Slack**: on the app's **Home** tab in Slack, select **Disconnect** to disconnect your Claude account
* **Slack connector**: go to [**Customize > Connectors**](https://claude.ai/customize/connectors), find **Slack**, and select **Disconnect**

> [!NOTE]
>
> Disconnecting removes your account connection and deletes past conversations within 30 days.

## Privacy and data

Conversations with Claude in Slack are kept apart from your claude.ai history:

* Conversations you start in Slack don't appear in your claude.ai chat history. Each platform keeps its own conversation history
* If you disconnect, your Slack conversations with Claude are deleted within 30 days
* Your workspace's Slack retention policies apply to the messages in Slack

## Next steps

* [Claude Tag](/docs/claude-tag/overview): the current product, which gives your team one Claude identity set up by an admin
* [Add a connector from the directory](/docs/connectors/getting-started#add-a-connector-from-the-directory): find a connector for another service in the directory and connect it
* [Connectors directory](/docs/connectors/directory): browse verified and community integrations